---
title: Claude Haiku 4.5
url: https://platform.claude.com/docs/en/models/haiku-4-5/overview
description: "Claude Haiku 4.5 reference: lifecycle status, model IDs on every platform, context window, output limits, pricing, and migration resources. Claude Haiku 4.5 is a legacy model; Claude Haiku 5.5 is the current Haiku model."
---

**Legacy.** Released October 15, 2025.

Although Claude Haiku 4.5 is still available, you should consider migrating to Claude Haiku 5.5. [See Claude Haiku 5.5](https://platform.claude.com/docs/en/models/haiku-5-5/overview) · [Migrate to Claude Haiku 5.5](https://platform.claude.com/docs/en/models/haiku-5-5/migration-guide)

Model ID: `claude-haiku-4-5-20251001`

Context window: 200K tokens · Max output: 64K tokens · Input pricing: $1 / MTok · Output pricing: $5 / MTok

[Announcement](https://www.anthropic.com/news/claude-haiku-4-5)

## How it compares to the current lineup

| Model | Context | Max output | Price / MTok | Thinking | Default effort | Knowledge cutoff |
| :---- | :---- | :---- | :---- | :---- | :---- | :---- |
| [Claude Fable 5.2](https://platform.claude.com/docs/en/models/fable-5-2/overview) | 1M | 128K | $8 / $40 | Adaptive (always on) | `high` | Jun 2026 |
| [Claude Opus 5.6](https://platform.claude.com/docs/en/models/opus-5-6/overview) | 1M | 128K | $4 / $20 | Adaptive (always on) | `medium` | Oct 2026 |
| [Claude Sonnet 5.6](https://platform.claude.com/docs/en/models/sonnet-5-6/overview) | 1M | 128K | $2 / $10 | Adaptive (always on) | `medium` | Oct 2026 |
| [Claude Haiku 5.5](https://platform.claude.com/docs/en/models/haiku-5-5/overview) | 1M | 128K | From $0.10 / $0.50 | Adaptive | `medium` | Jun 2026 |
| **Claude Haiku 4.5** (this model) | 200K | 64K | $1 / $5 | Extended | — | Feb 2025 |

* **Context:** 1M tokens is roughly 555k words or 2.5M Unicode characters on the current tokenizer (introduced with Claude Opus 4.7); models before it fit about 750k words in 1M tokens. 200k tokens is roughly 150k words.
* **Max output:** Synchronous Messages API limit. On the Message Batches API, Claude Opus 5.5, Claude Opus 5, Claude Sonnet 5.5, Claude Sonnet 5, Claude Haiku 5.5, Claude Opus 4.8, Claude Opus 4.7, Claude Opus 4.6, and Claude Sonnet 4.6 support up to 300k output tokens with the output-300k-2026-03-24 beta header.
* **Price / MTok:** Input / output, base price per million tokens. Batch API requests are 50% off; prompt caching reads cost 10% of the base input price (2.5% on Claude Fable 5.2, Claude Mythos 5.2, Claude Fable 5.1, and Claude Mythos 5.1, 5% on Claude Opus 5.6, Claude Opus 5.5, Claude Sonnet 5.6, and Claude Sonnet 5.5). See Pricing for the full list.
* **Thinking:** Adaptive thinking lets the model decide how much to think, steered by effort. Extended thinking is the manual budget\_tokens mode on earlier models.
* **Default effort:** The effort parameter’s default on the Claude API. Models without a value don’t support the parameter.
* **Knowledge cutoff:** Reliable knowledge cutoff: the date through which the model’s knowledge is most extensive and reliable.

## Specifications

### Model IDs

| Platform | Model ID |
| :---- | :---- |
| Claude API | `claude-haiku-4-5-20251001` |
| Claude API alias | `claude-haiku-4-5` |
| [Amazon Bedrock](https://platform.claude.com/docs/en/build-with-claude/claude-in-amazon-bedrock) | `anthropic.claude-haiku-4-5` |
| [Amazon Bedrock (bedrock-runtime)](https://platform.claude.com/docs/en/build-with-claude/claude-on-amazon-bedrock-legacy) | `global.anthropic.claude-haiku-4-5-20251001-v1:0` |
| [Claude Models on Google Cloud (Google managed)](https://platform.claude.com/docs/en/build-with-claude/claude-models-on-google-cloud/google-managed) | `claude-haiku-4-5@20251001` |
| [Microsoft Foundry](https://platform.claude.com/docs/en/build-with-claude/claude-in-microsoft-foundry) | `claude-haiku-4-5` |
| [Claude Platform on AWS](https://platform.claude.com/docs/en/build-with-claude/claude-platform-on-aws) | `claude-haiku-4-5` |
| [Claude Models on Google Cloud (Anthropic managed)](https://platform.claude.com/docs/en/build-with-claude/claude-models-on-google-cloud/anthropic-managed) | `claude-haiku-4-5-20251001` |

### Pricing

| Feature | Value |
| :---- | :---- |
| Input | $1 / MTok |
| Output | $5 / MTok |
| [5m cache write](https://platform.claude.com/docs/en/build-with-claude/prompt-caching) | $1.25 / MTok |
| [1h cache write](https://platform.claude.com/docs/en/build-with-claude/prompt-caching) | $2 / MTok |
| [Cache read](https://platform.claude.com/docs/en/build-with-claude/prompt-caching) | $0.10 / MTok |
| [Batch API](https://platform.claude.com/docs/en/build-with-claude/batch-processing) | 50% discount on input and output |

[Full price list](https://platform.claude.com/docs/en/about-claude/pricing)

### Capabilities

| Feature | Value |
| :---- | :---- |
| [Context window](https://platform.claude.com/docs/en/build-with-claude/context-windows) | 200K tokens |
| Max output | 64K tokens |
| [Thinking](https://platform.claude.com/docs/en/build-with-claude/thinking) | Extended |
| [Default effort](https://platform.claude.com/docs/en/build-with-claude/effort) | Not supported |
| Input → output | Text and images → text |
| Reliable knowledge cutoff | Feb 2025 |
| Training data cutoff | Jul 2025 |

### Availability

| Feature | Value |
| :---- | :---- |
| [Status](https://platform.claude.com/docs/en/about-claude/model-deprecations) | Active (legacy) |
| Released | October 15, 2025 |
| Retirement | Not sooner than October 15, 2026 |
| Platforms | Claude API, [Amazon Bedrock](https://platform.claude.com/docs/en/build-with-claude/claude-in-amazon-bedrock), [Amazon Bedrock (bedrock-runtime)](https://platform.claude.com/docs/en/build-with-claude/claude-on-amazon-bedrock-legacy), [Claude Models on Google Cloud (Google managed)](https://platform.claude.com/docs/en/build-with-claude/claude-models-on-google-cloud/google-managed), [Microsoft Foundry](https://platform.claude.com/docs/en/build-with-claude/claude-in-microsoft-foundry), [Claude Platform on AWS](https://platform.claude.com/docs/en/build-with-claude/claude-platform-on-aws), [Claude Models on Google Cloud (Anthropic managed)](https://platform.claude.com/docs/en/build-with-claude/claude-models-on-google-cloud/anthropic-managed) |

## Good to know

* `claude-haiku-4-5` is a convenience alias that resolves to the pinned snapshot `claude-haiku-4-5-20251001`. See [Model IDs and versioning](https://platform.claude.com/docs/en/about-claude/models/model-ids-and-versions).
* Claude Haiku 4.5 uses manual extended thinking (`thinking.type: "enabled"`), not adaptive thinking.
* Query limits and capabilities programmatically with the [Models API](https://platform.claude.com/docs/en/api/models/list).

## Resources

<CardGroup cols={3}>
  <Card title="Migrate to Claude Haiku 5.5" icon="arrows-left-right" href="https://platform.claude.com/docs/en/models/haiku-5-5/migration-guide">
    What changes when moving from Claude Haiku 4.5 to Claude Haiku 5.5.
  </Card>

  <Card title="Claude Haiku 5.5" icon="arrow-right" href="https://platform.claude.com/docs/en/models/haiku-5-5/overview">
    The current Haiku model: overview, specs, and resources.
  </Card>

  <Card title="Extended thinking" icon="brain" href="https://platform.claude.com/docs/en/build-with-claude/extended-thinking">
    Claude Haiku 4.5 supports manual extended thinking with `budget_tokens`.
  </Card>
</CardGroup>

## Reference

<CardGroup cols={3}>
  <Card title="System prompt" icon="text" href="https://platform.claude.com/docs/en/release-notes/system-prompts/overview#claude-haiku-4-5">
    The system prompt Claude Haiku 4.5 uses on claude.ai and the Claude apps.
  </Card>

  <Card title="System card" icon="file" href="https://www.anthropic.com/claude-haiku-4-5-system-card">
    Safety evaluations and deployment decisions for Claude Haiku 4.5.
  </Card>

  <Card title="Pricing" icon="coins" href="https://platform.claude.com/docs/en/about-claude/pricing">
    Full price list, including batch discounts and prompt caching rates.
  </Card>

  <Card title="Model IDs and versioning" icon="fingerprint" href="https://platform.claude.com/docs/en/about-claude/models/model-ids-and-versions">
    How model IDs, aliases, and pinned snapshots work.
  </Card>

  <Card title="Model deprecations" icon="clock" href="https://platform.claude.com/docs/en/about-claude/model-deprecations">
    Lifecycle status and retirement commitments for every Claude model.
  </Card>

  <Card title="Amazon Bedrock (bedrock-runtime)" icon="cloud" href="https://platform.claude.com/docs/en/build-with-claude/claude-on-amazon-bedrock-legacy">
    Claude Haiku 4.5 is also on the `bedrock-runtime` endpoint (the InvokeModel and Converse APIs), with Bedrock-style model IDs.
  </Card>
</CardGroup>